# Overview
Source: https://modelcontextprotocol.io/specification/2026-07-28/basic/index

The Model Context Protocol consists of several key components that work together:

* **Base Protocol**: Core JSON-RPC message types
* **Versioning and Compatibility**: Protocol version negotiation, extension negotiation, and interoperability with earlier protocol revisions
* **Message Patterns**: Messaging patterns supported by the core protocol including request and response, multi round-trip requests (MRTR), and subscribe and notify
* **Authorization**: Authentication and authorization framework for HTTP-based transports
* **Server Features**: Resources, prompts, and tools exposed by servers
* **Client Features**: Elicitation provided by clients; sampling and root directory lists are [deprecated](/specification/2026-07-28/deprecated)
* **Utilities**: Cross-cutting concerns like argument completion and pagination; logging is [deprecated](/specification/2026-07-28/deprecated)

All implementations **MUST** support the base protocol, versioning,
and the message patterns. Other components **MAY** be implemented based on the specific needs of the
application.

These protocol layers establish clear separation of concerns while enabling rich
interactions between clients and servers. The modular design allows implementations to
support exactly the features they need.

## Messages

All messages between MCP clients and servers **MUST** follow the
[JSON-RPC 2.0](https://www.jsonrpc.org/specification) specification. The protocol defines
these types of messages:

### Requests

[Requests](/specification/2026-07-28/schema#jsonrpcrequest) are sent from the client to the server, to initiate an operation.

```typescript theme={null}
{
  jsonrpc: "2.0";
  id: string | number;
  method: string;
  params?: {
    [key: string]: unknown;
  };
}
```

* Requests **MUST** include a string or integer ID.
* Unlike base JSON-RPC, the ID **MUST NOT** be `null`.
* The request ID **MUST NOT** match the ID of any other request the sender has issued and
  not yet received a response for.

### Responses

Responses are sent in reply to requests, containing either the result or error of the operation.

#### Result Responses

[Result responses](/specification/2026-07-28/schema#jsonrpcresultresponse) are sent when the operation completes successfully.

```typescript theme={null}
{
  jsonrpc: "2.0";
  id: string | number;
  result: {
    resultType: string;
    [key: string]: unknown;
  };
}
```

* Result responses **MUST** include the same ID as the request they correspond to.
* Result responses **MUST** include a `result` field.
* The `result` **MAY** follow any JSON object structure.
* The `result` **MUST** include a `resultType` field to indicate the type of the result.

##### ResultType

The `resultType` field in a result indicates the type of the result being returned. MCP supports polymorphic result types,
allowing servers to return different structures based on the outcome of the request. The `resultType` field is a string that clients
can use to determine how to parse and handle the `result` object.

* A `resultType` of `"complete"` indicates the request completed successfully and the result contains the final content.
* A `resultType` of `"input_required"` indicates the request is incomplete and more information is needed to process the request. The result contains an [`InputRequiredResult`](/specification/2026-07-28/basic/patterns/mrtr#inputrequiredresult) object with additional information needed.
* Extensions **MAY** add additional `ResultType` values. The set of supported `ResultType` values **MUST** be created from the set defined in the core protocol and include any additional values of supported extensions that are advertised via capabilities.
* A `resultType` of any value unrecognized by the client **MUST** be considered invalid.
* For backward compatibility with servers implementing earlier protocol versions, which do not include `resultType`, clients **MUST** treat an absent `resultType` as `"complete"`.

#### Error Responses

[Error responses](/specification/2026-07-28/schema#jsonrpcerrorresponse) are sent when the operation fails or encounters an error.

```typescript theme={null}
{
  jsonrpc: "2.0";
  id?: string | number;
  error: {
    code: number;
    message: string;
    data?: unknown;
  }
}
```

* Error responses **MUST** include the same ID as the request they correspond to (except in error cases where the ID could not be read due to a malformed request).
* Error responses **MUST** include an `error` field with a `code` and `message`.
* Error codes **MUST** be integers.
* Error responses **MAY** include a `data` member with additional information of any type, such
  as nested errors.

#### Error Codes

MCP uses the standard JSON-RPC 2.0 error codes (`-32700`, `-32600` to `-32603`)
for general protocol failures.

JSON-RPC 2.0 reserves the range `-32000` to `-32099` for implementation-defined
server errors. MCP partitions this range as follows:

* **`-32000` to `-32019` — legacy.** Codes in this sub-range were allocated by
  implementations before this policy was introduced. New codes **MUST NOT** be
  allocated in this sub-range, and new implementations **SHOULD NOT** use codes
  from this sub-range at all. Apart from `-32002` (see below), receivers
  **MUST NOT** assume any specific meaning for these codes.
* **`-32020` to `-32099` — reserved for the MCP specification.** Error codes
  in this sub-range are defined exclusively by the MCP specification and
  recorded in the [schema](/specification/2026-07-28/schema). Implementations
  **MUST NOT** emit any code from this sub-range that is not defined by this
  specification and **MUST** use defined codes only with their specified
  meanings.

MCP defines the following error codes:

| Code | Name |
| - | - |
| `-32020` | [`HeaderMismatch`](/specification/2026-07-28/schema#headermismatcherror) |
| `-32021` | [`MissingRequiredClientCapability`](/specification/2026-07-28/schema#missingrequiredclientcapabilityerror) |
| `-32022` | [`UnsupportedProtocolVersion`](/specification/2026-07-28/schema#unsupportedprotocolversionerror) |

Codes defined by earlier protocol versions remain reserved and will not be
reused. Implementations of this protocol version **MUST NOT** emit these codes:

* `-32002` — resource not found (2025-11-25 and earlier; replaced by `-32602`).
  Clients [**SHOULD** still
  accept `-32002`](/specification/2026-07-28/server/resources#error-handling) from
  servers implementing earlier versions.
* `-32042` — URL elicitation required (2025-11-25 only).

Errors that are purely local to an implementation (for example, a request
timeout raised inside an SDK) are not currently assigned codes by this
specification. Implementations surfacing local errors in JSON-RPC-shaped
structures should ensure they cannot be mistaken for errors received from the
peer. Future versions of the specification may define standard codes for
common local error conditions in the reserved sub-range.

New error codes for purposes not defined by this specification **SHOULD** be
allocated outside the JSON-RPC reserved range (`-32768` to `-32000`); the
remainder of the integer space is available for application-defined errors.

### Notifications

[Notifications](/specification/2026-07-28/schema#jsonrpcnotification) are sent from the client to the server or vice versa, as a one-way message.
The receiver **MUST NOT** send a response.

```typescript theme={null}
{
  jsonrpc: "2.0";
  method: string;
  params?: {
    [key: string]: unknown;
  };
}
```

* Notifications **MUST NOT** include an ID.

### Message Patterns

The Model Context Protocol (MCP) supports several [Message Patterns](/specification/2026-07-28/basic/patterns) that define how clients and servers interact:

1. **[Request and Response](/specification/2026-07-28/basic/patterns#request-and-response)**: A client sends a request to the server, and the server responds with a result or error.
2. **[Multi Round-Trip Requests (MRTR)](/specification/2026-07-28/basic/patterns#multi-round-trip-requests)**: A server requires additional client input (e.g. elicitation) to complete a request.
3. **[Subscribe and Notify](/specification/2026-07-28/basic/patterns#subscribe-and-notify)**: A client subscribes to a stream of notifications from the server, which are sent as they occur.

## Statelessness

The Model Context Protocol (MCP) is a **stateless protocol**: all the
information needed to process a request is contained in the request itself.
A server processes each request independently; no state should be inferred
from previous requests, even those on the same connection or stream.

Specifically:

* Servers **MUST NOT** rely on prior requests over the same connection to
  establish context (e.g., capabilities, protocol version, client identity).
  Every request supplies this metadata in its [`_meta`](#_meta) field.
* Servers **SHOULD** be prepared to handle requests associated with multiple
  tasks, threads, or conversations.
* Servers **SHOULD NOT** require that a client reuse the same connection or process to
  perform related operations.
* Clients **SHOULD NOT** use an individual task, thread, or conversation as the
  lifetime boundary for the stdio process.
* State that needs to span multiple requests (e.g., long-running tasks,
  application-level handles) **MUST** be referenced by an explicit identifier
  the client passes on each request.

> [!NOTE]
>
> This implies that an open connection, such as a STDIO process, is not a
> conversation or session: clients may interleave unrelated requests on the same
> transport, and a server must not treat connection or process identity as a
> proxy for conversation or session continuity.

Long-lived requests like
[`subscriptions/listen`](/specification/2026-07-28/basic/patterns/subscriptions)
remain request/response; the response is just an open stream of notifications.
Their state is scoped to the request itself, not to the connection underneath.

> [!NOTE]
>
> For a walkthrough of how the per-request model maps to SDK code, see the
> [Architecture guide](/docs/2026-07-28/learn/architecture#example).

## Auth

MCP provides an [Authorization](/specification/2026-07-28/basic/authorization) framework for use with HTTP.
Implementations using an HTTP-based transport **SHOULD** conform to this specification,
whereas implementations using STDIO transport **SHOULD NOT** follow this specification,
and instead retrieve credentials from the environment.

Additionally, clients and servers **MAY** negotiate their own custom authentication and
authorization strategies.

For further discussions and contributions to the evolution of MCP's auth mechanisms, join
us in
[GitHub Discussions](https://github.com/modelcontextprotocol/specification/discussions)
to help shape the future of the protocol!

## Schema

The full specification of the protocol is defined as a
[TypeScript schema](https://github.com/modelcontextprotocol/specification/blob/main/schema/2026-07-28/schema.ts).
This is the source of truth for all protocol messages and structures.

There is also a
[JSON Schema](https://github.com/modelcontextprotocol/specification/blob/main/schema/2026-07-28/schema.json),
which is automatically generated from the TypeScript source of truth, for use with
various automated tooling.

## JSON Schema Usage

The Model Context Protocol uses JSON Schema for validation throughout the protocol. This section clarifies how JSON Schema should be used within MCP messages.

### Schema Dialect

MCP supports JSON Schema with the following rules:

1. **Default dialect**: When a schema does not include a `$schema` field, it defaults to [JSON Schema 2020-12](https://json-schema.org/draft/2020-12/schema)
2. **Explicit dialect**: Schemas MAY include a `$schema` field to specify a different dialect
3. **Supported dialects**: Implementations MUST support at least 2020-12 and SHOULD document which additional dialects they support
4. **Recommendation**: Implementors are RECOMMENDED to use JSON Schema 2020-12.

### Example Usage

#### Default dialect (2020-12):

```json theme={null}
{
  "type": "object",
  "properties": {
    "name": { "type": "string" },
    "age": { "type": "integer", "minimum": 0 }
  },
  "required": ["name"]
}
```

#### Explicit dialect (draft-07):

```json theme={null}
{
  "$schema": "http://json-schema.org/draft-07/schema#",
  "type": "object",
  "properties": {
    "name": { "type": "string" },
    "age": { "type": "integer", "minimum": 0 }
  },
  "required": ["name"]
}
```

### Implementation Requirements

* Clients and servers **MUST** support JSON Schema 2020-12 for schemas without an explicit `$schema` field
* Clients and servers **MUST** validate schemas according to their declared or default dialect. They **MUST** handle unsupported dialects gracefully by returning an appropriate error indicating the dialect is not supported.
* Clients and servers **SHOULD** document which schema dialects they support

### Schema Validation

* Schemas **MUST** be valid according to their declared or default dialect

### `$ref` Resolution

JSON Schema 2020-12 permits `$ref` to point at an absolute URI. Implementations **MUST NOT**
automatically dereference `$ref` values that resolve to a network URI, including a relative `$ref`
such as `address.json` under an `https:` `$id`.

Implementations **MAY** offer an opt-in mode that fetches non-local `$ref`s but it
**MUST** be disabled by default and **SHOULD** enforce an allowlist of hosts or at
minimum reject loopback, link-local, and private network addresses, apply timeouts and
size limits, and log dereferenced URIs.

Schemas that fail to validate due to an unresolved external `$ref` **SHOULD** be rejected
rather than silently treated as permissive.

### Composition-Keyword Resource Use

Composition keywords (`anyOf`, `oneOf`, `allOf`, `if`/`then`/`else`) and `$defs` enable
expressive schemas but can be expensive to validate. Implementations **SHOULD** apply
reasonable bounds, such as a maximum schema depth, a cap on the total number of subschemas,
or a per-validation time budget, to prevent a malicious schema from acting as a Denial-of-Service
vector against the validator.

## General fields

### `_meta`

The `_meta` property/parameter is used by MCP to allow clients and servers
to attach additional metadata to their interactions.

Certain key names are reserved by MCP for protocol-level metadata, as specified below;
implementations **MUST NOT** make assumptions about values at these keys.

**Key name format:** valid `_meta` key names have two segments: an optional **prefix**, and a **name**.

**Prefix:**

* If specified, MUST be a series of labels separated by dots (`.`), followed by a slash (`/`).
  * Labels MUST start with a letter and end with a letter or digit; interior characters can be letters, digits, or hyphens (`-`).
  * Implementations SHOULD use reverse DNS notation (e.g., `com.example/` rather than `example.com/`).
* Any prefix where the second label is `modelcontextprotocol` or `mcp` is **reserved** for MCP use.
  * For example: `io.modelcontextprotocol/`, `dev.mcp/`, `org.modelcontextprotocol.api/`, and `com.mcp.tools/` are all reserved.
  * However, `com.example.mcp/` is NOT reserved, as the second label is `example`.

**Name:**

* Unless empty, MUST begin and end with an alphanumeric character (`[a-z0-9A-Z]`).
* MAY contain hyphens (`-`), underscores (`_`), dots (`.`), and alphanumerics in between.

**Reserved keys:**

The following `_meta` keys are reserved by this specification:

| Key | Description | Defined in |
| - | - | - |
| `progressToken` | Opts the request into progress notifications | [Progress](/specification/2026-07-28/basic/patterns/progress) |
| `io.modelcontextprotocol/protocolVersion` | Protocol version for a request | Per-request protocol fields (below) |
| `io.modelcontextprotocol/clientInfo` | Client name and version | Per-request protocol fields (below) |
| `io.modelcontextprotocol/clientCapabilities` | Client capabilities relevant to a request | Per-request protocol fields (below) |
| `io.modelcontextprotocol/logLevel` | Minimum log level the server should emit for a request | [Logging](/specification/2026-07-28/server/utilities/logging) |
| `io.modelcontextprotocol/serverInfo` | Server name and version | Per-response protocol fields (below) |
| `io.modelcontextprotocol/subscriptionId` | Correlates a notification with its originating subscription | [Subscriptions](/specification/2026-07-28/basic/patterns/subscriptions) |
| `traceparent`, `tracestate`, `baggage` | OpenTelemetry trace context propagation | OpenTelemetry trace context (below) |

Official [extensions](/specification/2026-07-28/basic/versioning#extension-negotiation)
define additional `_meta` keys under the `io.modelcontextprotocol/` prefix, and
third-party extensions use their own vendor prefix.
In both cases the keys are specified in the extension's documentation.

**Per-request protocol fields:**

Client requests carry the following `io.modelcontextprotocol/*` fields in `_meta`;
fields marked as required **MUST** be included on every request. Servers use these
to identify the protocol version and capabilities in use without relying on any
prior connection state. See
[Versioning and Compatibility][lifecycle] for version negotiation rules.

| Key | Type | Required | Description |
| - | - | - | - |
| `io.modelcontextprotocol/protocolVersion` | `string` | Yes | Protocol version for this request (e.g., `"2026-07-28"`) |
| `io.modelcontextprotocol/clientInfo` | `Implementation` | No | Client name and version |
| `io.modelcontextprotocol/clientCapabilities` | `ClientCapabilities` | Yes | Client capabilities relevant to this request |
| `io.modelcontextprotocol/logLevel` | `LoggingLevel` | No | Minimum log level the server should emit for this request |

A request missing any required field is malformed; the server **MUST** reject it with
JSON-RPC error code `-32602` (Invalid params). On HTTP, the response status **MUST** be
`400 Bad Request`.

Clients **SHOULD** include `io.modelcontextprotocol/clientInfo` on every request
unless specifically configured not to do so.

A server **MUST NOT** rely on capabilities the client has not declared. If
processing a request requires a capability the client did not include in
`io.modelcontextprotocol/clientCapabilities`, the server **MUST** return a
[`MissingRequiredClientCapabilityError`](/specification/2026-07-28/schema#missingrequiredclientcapabilityerror)
(`-32021`) whose `data.requiredCapabilities` lists the missing capabilities. On
HTTP, the response status **MUST** be `400 Bad Request`.

**Per-response protocol fields:**

Servers **SHOULD** include the following `io.modelcontextprotocol/*` field in
every result's `_meta`, unless specifically configured not to do so, to
identify themselves without relying on any prior connection state:

| Key | Type | Required | Description |
| - | - | - | - |
| `io.modelcontextprotocol/serverInfo` | `Implementation` | No | Server name and version |

> [!NOTE]
>
> `io.modelcontextprotocol/clientInfo` and `io.modelcontextprotocol/serverInfo`
> are self-reported by the sender and are not verified by the protocol. They are
> intended for display, logging, and debugging. Implementations **SHOULD NOT**
> use them to change the behavior of the client or server, and **SHOULD NOT**
> rely on them for security decisions.

On notifications delivered via a [`subscriptions/listen`][subscriptions-listen] stream,
the server **MUST** include `io.modelcontextprotocol/subscriptionId` in `_meta` so the
client can correlate the notification with the originating subscription request.

[lifecycle]: /specification/2026-07-28/basic/versioning

[subscriptions-listen]: /specification/2026-07-28/basic/patterns/subscriptions

**OpenTelemetry trace context:**

As an exception to the prefix requirement above, the keys `traceparent`, `tracestate`, and
`baggage` are reserved for [OpenTelemetry](https://opentelemetry.io/) trace context propagation.
When present, their values MUST follow [W3C Trace Context](https://www.w3.org/TR/trace-context/)
and [W3C Baggage](https://www.w3.org/TR/baggage/) formats respectively.

This exception exists to maintain compatibility with existing implementations and
[OpenTelemetry semantic conventions for MCP](https://opentelemetry.io/docs/specs/semconv/gen-ai/mcp/).

Non-normative example of trace context in `_meta`:

```json theme={null}
{
  "jsonrpc": "2.0",
  "id": 2,
  "method": "tools/call",
  "params": {
    "name": "get_weather",
    "arguments": {
      "location": "New York"
    },
    "_meta": {
      "io.modelcontextprotocol/protocolVersion": "2026-07-28",
      "io.modelcontextprotocol/clientInfo": {
        "name": "ExampleClient",
        "version": "1.0.0"
      },
      "io.modelcontextprotocol/clientCapabilities": {},
      "traceparent": "00-0af7651916cd43dd8448eb211c80319c-00f067aa0ba902b7-01"
    }
  }
}
```

### `icons`

The `icons` property provides a standardized way for servers to expose visual identifiers for their resources, tools, prompts, and implementations. Icons enhance user interfaces by providing visual context and improving the discoverability of available functionality.

Icons are represented as an array of `Icon` objects, where each icon includes:

* `src`: A URI pointing to the icon resource (required). This can be:
  * An HTTP/HTTPS URL pointing to an image file
  * A data URI with base64-encoded image data
* `mimeType`: Optional MIME type if the server's type is missing or generic
* `sizes`: Optional array of size specifications (e.g., `["48x48"]`, `["any"]` for scalable formats like SVG, or `["48x48", "96x96"]` for multiple sizes)
* `theme`: Optional theme preference (`light` or `dark`) for the icon background

**Required MIME type support:**

Clients that support rendering icons **MUST** support at least the following MIME types:

* `image/png` - PNG images (safe, universal compatibility)
* `image/jpeg` (and `image/jpg`) - JPEG images (safe, universal compatibility)

Clients that support rendering icons **SHOULD** also support:

* `image/svg+xml` - SVG images (scalable but requires security precautions as noted below)
* `image/webp` - WebP images (modern, efficient format)

**Security considerations:**

Consumers of icon metadata **MUST** take appropriate security precautions when handling icons to prevent compromise:

* Treat icon metadata and icon bytes as untrusted inputs and defend against network, privacy, and parsing risks.
* Ensure that the icon URI is either a HTTPS or `data:` URI. Clients **MUST** reject icon URIs that use unsafe schemes and redirects, such as `javascript:`, `file:`, `ftp:`, `ws:`, or local app URI schemes.
  * Disallow scheme changes and redirects to hosts on different origins.
* Be resilient against resource exhaustion attacks stemming from oversized images, large dimensions, or excessive frames (e.g., in GIFs).
  * Consumers **MAY** set limits for image and content size.
* Fetch icons without credentials. Do not send cookies, `Authorization` headers, or client credentials.
* Verify that icon URIs are from the same origin as the server. This minimizes the risk of exposing data or tracking information to third-parties.
* Exercise caution when fetching and rendering icons as the payload **MAY** contain executable content (e.g., SVG with [embedded JavaScript](https://www.w3.org/TR/SVG11/script.html) or [extended capabilities](https://www.w3.org/TR/SVG11/extend.html)).
  * Consumers **MAY** choose to disallow specific file types or otherwise sanitize icon files before rendering.
* Validate MIME types and file contents before rendering. Treat the MIME type information as advisory. Detect content type via magic bytes; reject on mismatch or unknown types.
  * Maintain a strict allowlist of image types.

**Usage:**

Icons can be attached to:

* `Implementation`: Visual identifier for the MCP server/client implementation
* `Tool`: Visual representation of the tool's functionality
* `Prompt`: Icon to display alongside prompt templates
* `Resource`: Visual indicator for different resource types

Multiple icons can be provided to support different display contexts and resolutions. Clients should select the most appropriate icon based on their UI requirements.