# Versioning and Compatibility
Source: https://modelcontextprotocol.io/specification/2026-07-28/basic/versioning

This page defines how a client and server agree on what they are speaking:
the protocol version, declared on every request; optional extensions,
negotiated through capabilities; and interoperability with earlier,
handshake-based protocol revisions.

There is no negotiation handshake. Every request carries its protocol
version, and the server accepts or rejects each request independently:

```mermaid theme={null}
sequenceDiagram
    participant Client
    participant Server

    Client->>Server: request (with `_meta`)
    alt server supports requested version
        Server-->>Client: result
    else version unsupported
        Server-->>Client: UnsupportedProtocolVersionError
        Note over Client,Server: Client retries with a mutually supported version
    end
```

## Terminology

This page uses the following terms for interoperability across protocol
revisions:

* **Modern**: protocol versions that convey version, identity, and
  capabilities as per-request metadata (revision `2026-07-28` and later).
* **Legacy**: protocol versions that establish a session with an
  `initialize` handshake (`2025-11-25` and earlier).
* **Dual-era**: an implementation that supports both modern and legacy
  versions.

## Protocol Version Negotiation

Every request declares the protocol version it is using in its
[`_meta`](/specification/2026-07-28/basic/index#_meta) field. On HTTP, this is
also carried in the
[`MCP-Protocol-Version` header](/specification/2026-07-28/basic/transports/streamable-http#protocol-version-header).

If the server does not implement the requested version (whether the version
is unknown to the server, or is a known version the server has chosen not to
support), it **MUST** respond with an
[`UnsupportedProtocolVersionError`](/specification/2026-07-28/schema#unsupportedprotocolversionerror)
listing the versions it does support:

```json theme={null}
{
  "jsonrpc": "2.0",
  "id": 1,
  "error": {
    "code": -32022,
    "message": "Unsupported protocol version",
    "data": {
      "supported": ["2026-07-28", "2025-11-25"],
      "requested": "1900-01-01"
    }
  }
}
```

The client **SHOULD** select a mutually supported version from the `supported`
list and retry the request, or surface an error to the user if no compatible
version exists.

Servers **MUST** implement
[`server/discover`](/specification/2026-07-28/server/discover). Clients
**MAY** call it before sending any other requests to learn the server's
supported versions up front, but are not required to: a client is free to
invoke any RPC inline and handle `UnsupportedProtocolVersionError` if its
preferred version is not supported.

## Extension Negotiation

Clients and servers can negotiate support for optional
[extensions](/extensions/overview) beyond the core protocol. Extensions
are advertised in the `extensions` field of capabilities, which is a map of
extension identifiers to per-extension settings objects. Extension identifiers
**MUST** follow the [`_meta` key naming rules](/specification/2026-07-28/basic/index#_meta),
with a mandatory prefix.

The following is an example of a client that advertises the
[MCP Apps extension](/extensions/apps/overview) identified as `io.modelcontextprotocol/ui`:

```json theme={null}
{
  "_meta": {
    "io.modelcontextprotocol/clientCapabilities": {
      "extensions": {
        "io.modelcontextprotocol/ui": {
          "mimeTypes": ["text/html;profile=mcp-app"]
        }
      }
    }
  }
}
```

The following is an example of a server that advertises the
[Tasks extension](/extensions/tasks/overview) identified as `io.modelcontextprotocol/tasks`
in its `server/discover` result:

```json theme={null}
{
  "capabilities": {
    "tools": {},
    "extensions": {
      "io.modelcontextprotocol/tasks": {}
    }
  }
}
```

Each extension specifies the schema of its settings object; an empty object
indicates support with no additional settings.

If one party supports an extension but the other does not, the supporting
party **MUST** either revert to core protocol behavior or reject the request
with an appropriate error. Extensions **SHOULD** document their expected
fallback behavior.

## Backward Compatibility with Initialization-Based Versions

A server that wishes to support both [legacy](#terminology) clients (which
expect an `initialize` handshake) and [modern](#terminology) clients (which
use per-request metadata) **MAY** implement both behaviors.

A client that needs to interoperate with both kinds of servers detects the
server's era with transport-specific mechanics, specified in the binding
pages:

* [stdio](/specification/2026-07-28/basic/transports/stdio#backward-compatibility):
  probe with `server/discover` and fall back on any error that is not a
  recognized modern error.
* [Streamable HTTP](/specification/2026-07-28/basic/transports/streamable-http#backward-compatibility):
  attempt a modern request and inspect the body of a `400 Bad Request`
  before falling back.

In both cases, a recognized modern JSON-RPC error (such as
[`UnsupportedProtocolVersionError`](/specification/2026-07-28/schema#unsupportedprotocolversionerror))
identifies a modern server: the client retries with a supported version
rather than falling back. Anything else identifies a legacy server.

The era determination is a property of the server, not of an individual
request. Clients **SHOULD** cache the result for the lifetime of the server
process (stdio) or origin (HTTP), and **MAY** persist it across restarts of
the same server configuration, re-probing if the cached assumption later
fails.

A server that supports only [modern](#terminology) versions **SHOULD** name
the protocol versions it supports in any error it returns to an `initialize`
request, on any transport: legacy clients have no fall-forward mechanism, and
this message may be the only diagnostic they can surface to users.

### Compatibility Matrix

The following matrix summarizes the expected outcome of every combination of
client and server era:

| Client | Server | Outcome |
| - | - | - |
| Modern | Modern | Works. `server/discover` is optional; version mismatches surface as `UnsupportedProtocolVersionError` and the client retries with a mutually supported version. |
| Modern | Legacy | Fails. The server may reject the request with an implementation-defined error, stay silent, or even process an era-ambiguous method under legacy semantics. On stdio, clients **SHOULD** send `server/discover` first to fail deterministically; the client then surfaces an actionable error to the user. |
| Modern | Dual-era | Works. `server/discover` is optional; version mismatches surface as `UnsupportedProtocolVersionError` and the client retries with a mutually supported version. The server serves the client statelessly according to that version. |
| Dual-era | Modern | Works. The stdio probe returns a `DiscoverResult` (or `UnsupportedProtocolVersionError`); on HTTP, the first modern request succeeds or returns a modern error. The client stays modern. |
| Dual-era | Legacy | Works. stdio: the probe returns a non-modern error or times out, and the client falls back to `initialize`. HTTP: the modern request returns a `4xx` without a recognized modern error body, and the client falls back to `initialize` (and possibly further to the deprecated HTTP+SSE transport). |
| Dual-era | Dual-era | Works. The stdio probe returns a `DiscoverResult` (or `UnsupportedProtocolVersionError`); on HTTP, the first modern request succeeds or returns a modern error. If there is a mutually supported modern version, the client stays modern. |
| Legacy | Modern | Fails. stdio: the server rejects `initialize` with a JSON-RPC error; the exact code is implementation-defined (`initialize` is an unknown method and the request also lacks the required `_meta` fields). HTTP: the request is missing the required headers and is rejected per [server validation](/specification/2026-07-28/basic/transports/streamable-http#server-validation) with `400 Bad Request` (a client on the deprecated HTTP+SSE transport fails at its opening `GET` instead). Legacy clients have no fall-forward mechanism. |
| Legacy | Dual-era | Works. The server answers `initialize` and serves the client according to the negotiated legacy revision. |
| Legacy | Legacy | Works according to the legacy revision; out of scope for this document. |

A dual-era **server** selects its behavior from how the client opens:

* A request carrying modern per-request `_meta` is served statelessly
  according to this revision.
* An `initialize` request selects legacy semantics, scoped to the stdio
  process (stdio) or the session (HTTP), as specified by the negotiated
  legacy protocol version.

A dual-era server **MAY** serve both eras concurrently on the same endpoint
or process.